Claude Platform
Build frontier agents on the Claude Platform
Frontier models, harnesses, context management, and infrastructure designed to work together.
Save 50% with batch processing. Learn more (opens in new tab)
Fable 5.1
Next generation intelligence for long-running agents
- Multi-day autonomous projects
- Expert-level work for frontier research
- Prompt caching
- Read
- $0.25 / MTok
- Write
- $12.50 / MTok
- Input
- $10 / MTok
- Output
- $50 / MTok
Opus 5.5
Daily driver for agentic coding and enterprise work
- Long-horizon coding and large migrations
- Multi-step agents across enterprise tools and data
- Prompt caching
- Read
- $0.20 / MTok
- Write
- $5 / MTok
- Input
- $4 / MTok
- Output
- $20 / MTok
Sonnet 5.5
High-performance model for coding and agents
- Everyday coding and developer loops
- Customer-facing agents and multi-tool workflows at scale
- Prompt caching
- Read
- $0.10 / MTok
- Write
- $2.50 / MTok
- Input
- $2 / MTok
- Output
- $10 / MTok
Haiku 5.5
Fastest, most cost-effective model
- Real-time, latency-sensitive product experiences
- Sub-agents inside larger multi-model systems
- Prompt caching
- Prompts ≤ 100K tokens
- Read
- $0.01 / MTok
- Write
- $0.125 / MTok
Prompts > 100K tokens- Read
- $0.05 / MTok
- Write
- $0.625 / MTok
- Input
- Prompts ≤ 100K tokens
- $0.10 / MTok
- Prompts > 100K tokens
- $0.50 / MTok
- Output
- Prompts ≤ 100K tokens
- $0.50 / MTok
- Prompts > 100K tokens
- $2.50 / MTok
For workloads that need to run in the US, US-only inference is available at 1.1x pricing for input and output tokens. Learn more.
Get up to 2.5x faster speeds with fast mode for Opus 5.5 at 2x standard pricing. Learn more.
Prompt caching pricing reflects 5-minute TTL. Learn about extended prompt caching.
Access Claude’s frontier models through the Messages API to build with full control and customization.
Code execution
Run Python code, create visualizations, and analyze data in API calls.
Structured outputs
Ensure Claude's responses conform to your JSON schema.
Tool use
Allow Claude to interact with hundreds of external tools and APIs so it can perform a wider range of tasks.
Computer use
Let Claude see and operate a browser or desktop to automate work in applications that have no API.
Citations
Ground responses in source documents.
Files
Upload and reference documents across conversations.
Context window
Run more comprehensive and data-intensive use cases with up to 1 million tokens of context.
Compaction
Automatically summarize older context when approaching token limits.
Context editing
Automatically clear tool calls and results.
Web search and fetch
Bring current data from the web into Claude.
Build and deploy long-running agents at scale.
Security by design
Credentials stay out of the sandbox, encryption is built in, and state persists automatically.
Observable end to end
Session tracing records what every agent did and why, with built-in analytics to improve agent performance.
Built for Claude
The underlying harness is optimized for Claude. As the model improves, your agents improve with it.
Extend and customize what Claude can do.
Model Context Protocol (MCP)
Connect Claude to your tools and data through the open standard for AI integrations.
Skills
Teach Claude your expertise, procedures, and best practices through pre-built or customizable skills.
Memory stores
Agents remember across sessions, keeping memory files on your infrastructure.





Claude Marketplace
Use your existing Anthropic commitment to pay for Claude-powered solutions from our partners.
Controls and safeguards for your data.
Enterprise Frontier Safeguards
Gives eligible customers the privacy of zero data retention (ZDR) along with state-of-the-art safeguards for detecting misuse.
Residency
On your cloud provider, choose where your data is stored and where requests are processed, with regions in Asia-Pacific, Canada, Europe, and the United States.
Your data stays yours
By default, Anthropic does not use customer data from commercial deployments to train Claude.
Batch processing
Process large volumes of requests asynchronously at reduced cost.
Prompt caching
Give Claude background knowledge and examples to reduce costs by up to approximately 97% and latency by approximately 60% for long prompts.
Effort
Choose how hard Claude works on a task.
Advisor strategy (beta)
Faster, affordable models call more intelligent models to evaluate plans or work to improve performance.
Your command center, with analytics and controls built in.
Build your request
Classify all customer support tickets into the most relevant category. Here is the list of categories to choose from: {{CATEGORY_LIST}} Here is the content of the support ticket: {{TICKET_CONTENT}}
You are an AI assistant specialized in classifying customer support tickets. Your task is to analyze the content of a given ticket and assign it to the most appropriate category from a predefined list. You will also provide reasoning for your classification decision.
First, let's review the available categories:
<category_list>
{{CATEGORY_LIST}}
</category_list>
Now, here is the content of the support ticket you need to classify:
<ticket_content>
{{TICKET_CONTENT}}
</ticket_content>
Please follow these steps to complete the task:
– Carefully read and analyze the ticket content.
– Consider how the content relates to each of the available categories.
– Choose the most appropriate category for the ticket.
– Provide a detailed explanation of your reasoning process.
Use the following structure for your response:
<classification_analysis>
In this section, break down your thought process:
– Quote the most relevant parts of the ticket content.
– List each category and note how it relates to the ticket content.
– For each category, provide arguments for and against classifying the ticket into that category.
– Rank the top 3 most likely categories.
</classification_analysis>
<classification>
<category>Your chosen category goes here</category>
<reasoning>A concise summary of your reasoning for choosing this category</reasoning>
</classification>
Remember to be thorough in your analysis and clear in your explanation. Your goal is to provide an accurate classification with well-supported reasoning.
Build
Prototype prompts, upload skills and files, configure your agents.
Deploy
Run agents on hosted environments with vaults and memory.
Monitor
Track usage, cost, caching, and rate limits by model and by API key.
Manage
Control API keys, members, token limits, and security per workspace.
“Developers want agents that can take on real software work and finish it. In our testing across GitHub Copilot CLI and VS Code, Claude Opus 5.5 used among the fewest tokens and steps we measured. In VS Code, it solved more terminal tasks than Opus 5 in less than half the steps. More than making individual tasks more efficient, it’s making developers’ bigger projects more achievable.”
“For Lovable builders, Opus 5.5 means faster builds with the same quality, whether you’re starting from scratch or working on a live app. It gathers context once, makes fewer and more complete edits, and doesn’t get stuck retrying, finishing in a third to half fewer steps and using significantly fewer tokens along the way.”
“With Claude Opus 5.5, we’ve seen a clear improvement in token efficiency across our internal evaluations, as we’ve been able to complete the same tasks both cheaper and faster.”
“Financial firms need outputs that are consistently correct. At its lowest effort setting, Claude Opus 5.5 beat Opus 5 at high effort on our BigFinance Bench with about 60% fewer output tokens. Its answers are shorter and better structured, and its slides come out denser, more in line with industry standards.”
“Claude Opus 5.5 is the first model we’d default to at medium effort. In our testing it matched Opus 5 on high effort, while using 20 to 25% fewer output tokens. On long, messy investigations it always came back with a clear, actionable answer. This means our customers get more done for less.”
“Our customers use Box AI on enormous amounts of content, so speed and cost are a top priority. In our evaluations, Claude Opus 5.5 used a third of the tokens Opus 5 did, and its answers were 40% less verbose without losing accuracy. We expect that to matter a lot for teams running agents across their content in areas like financial services and the public sector.”

“In Epic’s early testing, Claude Sonnet 5.5 cleared the same quality bar you’d expect from a higher-tier model, holding up on a system design audit and a data-flow review. The new model managed tens of thousands of lines of code for gameplay system architecture, kept responses snappy, handled multi-hour tasks, and delivered with less prescriptive prompting.”
“Without changing any of our prompts, Claude Sonnet 5.5 did better than Sonnet 5 on almost all of our offline Slackbot evals, in fewer steps and with about 14% fewer output tokens. When someone gives Slackbot a task, quality and speed are what matter most, and Sonnet 5.5 allows Slackbot to deliver better outcomes for users, faster.”
“We fed Claude Sonnet 5.5 hundreds of real support use cases across replies and escalation requests. It made fewer wrong decisions and resolved tickets faster than the Claude models we use in production today. Tickets were processed 20% faster, getting our customers the help they need without the wait.”
“Claude Fable 5.1 is a leading model for our incident investigation evals, which use real production incidents to assess how effectively our agent, Bits Investigation, can produce root cause analyses. We evaluate our agent's output against root causes identified by our engineers. In these evaluations, it has demonstrated stronger reasoning than Opus 5 and has successfully diagnosed the most complex production incidents we've tested.”
“We're moving our Opus 5 traffic in Devin to Claude Fable 5.1 on launch day. It matched or edged out Fable 5 in our testing at a lower cost per task, and with the new cache read pricing a Fable-class model is finally economical for the workloads we'd kept on Opus, starting with code review.”
“We asked Claude Fable 5.1 to review a clinical research project for Rakuten Medical that three other frontier models had signed off on. It found a gap none of them had seen and insisted on testing it further. It then proposed a completely new hypothesis, turning a dataset we had written off into a new research direction in one afternoon. It's the first time a frontier model like Claude has empowered us to explore new research in this way.”
“The standout in Claude Fable 5.1 is the writing: more understandable, more meaningful, and it follows our writing guidance better. In blind tests against Fable 5, I preferred its writing and output. And in Canva Code it built a rhythm game with real music and on-beat gameplay matched to the level it generated, something no other model we tested delivered.”
“On our research suite, Claude Fable 5.1 set new best scores. On one task it came up with a novel solution along a completely different axis than we'd seen from other models or from human researchers in the past, which took its results well above the previous plateau. It's better at creative problem solving and getting that flash of insight you need to solve a difficult problem.”
“The decision to choose Claude was entirely data-driven. We tested multiple model providers side by side, and Claude consistently delivered the best results for case resolution rates and customer satisfaction scores.”
“The partnership with Anthropic has been exceptional—their guidance and support have helped our engineering teams maximize the models.”